Agents and products

Pay for partner platforms with budget you’ve already approved, or link your billing directly.

Customer stories

How CodeRabbit, Power Digital, and ThoughtSpot scale with Snowflake and Vercel on Claude Marketplace.

Read story (opens in new tab)

10 products

Chainguard

Secure your software supply chain with Chainguard, the trusted source for open source, built for engineers and AI agents.

Checkmarx

Find, prioritize, and fix vulnerabilities faster, with Claude-powered agents built for security and engineering teams.

CrowdStrike® Charlotte AI™

Accelerate outcomes with autonomous intelligence fueled by world-class expertise.

Cyera

Trust everything your AI can see and do. Secure your agents from the data layer up.

Doppel

Stop phishing against your people and AI agents before it becomes a breach, with an agentic social engineering defense platform.

Rubrik Code Guardian

Find the attack paths in your code that matter, and fix them first.

Runlayer

Discover, secure, and manage AI clients across your enterprise.

Tanium Cloud

Real-time visibility and control across every endpoint.

Tenable Hexa AI

Automate complex security workflows and transform exposure intelligence into continuous action.

Tines 3B

Build, deploy, and operationalize AI software securely, with enterprise-wide visibility and control.

They're Claude-powered software products from our partners, listed above. If you're eligible, you can put a portion of your Anthropic commitment toward purchases from participating partners. Some products also support linked billing, so Anthropic bills you directly for the Claude usage in them.

Yes, in two ways: Claude Marketplace purchases and linked billing.

Marketplace purchases: Eligible organizations with an Anthropic commitment can put a portion of it toward eligible agents and products on this page. The spend comes from budget you've already approved, so there's no new budget request.

Buying through Claude Marketplace is in limited preview. Talk to your account team or select “Request to buy” to see if you're eligible.

Linked billing: If a product supports it and Anthropic bills your Claude Platform organization directly, link it in the product. Anthropic bills you directly for the Claude usage, which can count toward your commitment. Linked billing is in beta and is separate from Marketplace purchases.

Both can use your commitment. When you buy through Claude Marketplace, your commitment goes toward the partner's product. With linked billing, Anthropic bills your Claude Platform organization directly for the Claude usage inside that product. Any subscription the product charges is billed separately.

Select “Request to buy” or contact your account team to check if you're eligible. If you are, your purchases count toward a portion of your Anthropic commitment.

Yes, if you're eligible. You may be able to expand or upgrade through Claude Marketplace. Talk to your account team to see what qualifies.

Linked billing lets you pay for Claude usage in a partner's product from your own Claude Platform organization, without sharing an API key. An Admin or Billing member approves the link once for your organization, and you can set a spend limit or unlink at any time. Linked billing is in beta.

No. Usage is billed to your Claude Platform organization under your existing billing terms. You can use an existing Anthropic commitment or pay as you go. Some promotional credits can't be used.

Go to the partner's product and choose to link your Claude organization. You sign in to Claude, set a monthly spend limit if you want one, and approve the link. You need the Admin or Billing role to approve. You can change the limit or unlink on the Linked platforms page in the Claude Console.

Your Claude Platform organization must be billed directly by Anthropic. Claude subscription plans (Pro, Max, Ultra, Team, and Enterprise) and organizations billed through a cloud provider can't use linked billing. Don't link if you need HIPAA, FERPA, or customer-managed encryption key (CMEK) coverage for this usage. Requests run in the partner's organization, so your data retention settings (including zero data retention) don't apply.

Submit your product, and our team will review it for eligibility. We list Claude-powered products built for the needs of enterprise customers.

Linked billing is in beta. Read the docs, then create an OAuth app in the Claude Console. Unless your organization has invoiced billing, Anthropic reviews your app before it goes live.