Plugins

Bring the tools you already use into every Claude conversation.

2453 plugins

Operational skill for installing, configuring, operating, and debugging CrowdSec (cscli, LAPI/CAPI, hub, bouncers, WA...

Install, configure, and integrate CKEditor 5 (free and premium) in any JavaScript project.

Prep for client meetings, handle follow-up, and pull briefs together from the tools you already use.

Governed catalog discovery for Informatica Intelligent Data Management Cloud.

Build and deploy on Val Town. Bundles the Val Town MCP server and platform skills (HTTP vals, cron/intervals, SQLite,...